Loading

Use server-side compaction to keep your AI agent working on long tasks

Lesson 1010 min

Writing a research report can take your AI agent hundreds of tool calls. Each tool call and its result add to the agent's conversation, which has to fit in Claude's context window. So the agent needs a way to make its conversation shorter as it goes.

Server-side compaction replaces the older messages with a summary that Claude writes. The summary is much shorter than those messages, so the agent can keep working.

With server-side compaction, you check the size of the conversation after each response. When the conversation gets close to the context window, you ask Claude for a summary and put the summary in place of the old messages.

Check whether the conversation is getting too big

After each response, add up input_tokens and output_tokens from the response's usage field. The next request repeats the last request and adds Claude's reply, so that total is roughly how big the next request will be.

When the total passes a limit you choose, ask for a summary. Set the limit well below the context window, because Claude has to read the whole conversation to summarize it.

Loading
Quick check

Your AI agent writes a long research report and uses server-side compaction. You plan to ask for a summary only once the API returns an error saying the conversation is too big. What goes wrong?

Get Claude to summarize the conversation

To ask for a summary, send one extra request with the compaction setting. Give it the whole conversation and the same system prompt and tools as your other requests, so Claude knows what the agent is working on. Also add the beta header compact-2026-09-04, which turns on this beta feature.

python
summary = client.beta.messages.create(
    model="claude-opus-5-5",
    max_tokens=16000,
    betas=["compact-2026-09-04"],
    system=system,  # the same system prompt
    tools=tools,  # the same tools
    messages=history,  # the whole conversation
    compaction={"type": "summarize"},
)

The API answers this request with one compaction block instead of a normal reply. The block contains the summary in plain text.

A summary doesn't always come back. So check stop_reason before you use the block:

If stop_reason isDo this
"compaction"Use the block.
"max_tokens"The summary was cut off. Send the summary request again with a larger max_tokens.
Anything elseLeave the conversation as it is, and ask again after the next response.

If the same reason comes back again, the docs list what to do for each one.

Continue the conversation from the summary

Once the summary comes back, replace everything in history with two messages: an assistant message that contains the compaction block, then the next message for Claude.

python
history = [
    {"role": "assistant", "content": summary.content},  # the block, as it came
    {"role": "user", "content": "Keep going with the task."},
]
Before the swap, history holds a list of user and assistant messages. After the swap, history holds an assistant message with the compaction block, which holds the summary, then the next user message.

Send the compaction block back exactly as it came. The block includes a signature, so the API rejects a block you changed. Send the beta header on every later request too, because each of those requests carries the block.

Once the summary replaces the old messages, Claude knows only what the summary says about them. If the summary leaves out a detail, Claude can't get it back. The summary is plain text, so images and documents in the old messages don't carry over. If a later request needs a PDF from before the summary, send that PDF again.

Quick check

Your AI agent is writing a research report. Early in the task, one of its requests included a PDF of survey results. After compaction, the agent needs Claude to read a chart in that PDF. What should the agent's next request do?

Key takeaways

  • Server-side compaction swaps your AI agent's older messages for a short summary, so the agent can keep working on a long task.
  • Ask for the summary while there's still room in the context window, because Claude has to read the whole conversation to write it.
  • Claude knows only what the summary says, so resend anything from the old messages that the agent still needs, such as a PDF.