Loading

Use the memory tool to save details your AI agent needs later

Lesson 1110 min

Compaction replaces your AI agent's older messages with a summary from Claude. A summary keeps the gist of the work. But the summary can leave out a detail the agent needs later, such as a rule you set at the start.

The memory tool lets Claude save notes in files. The files are outside the conversation, so Claude can still read the rule after a compaction.

Add the memory tool to your agent's requests

To turn on the memory tool, add this entry to the tools list in your agent's requests:

python
{"type": "memory_20250818", "name": "memory"}

That entry is all your requests need to turn on the memory tool. Unlike a tool you define yourself, the memory tool needs no input schema and no beta header.

But like a tool you define yourself, the memory tool doesn't save anything by itself. Claude asks to use the tool with one of the tool's six commands, such as create to save a note or view to read one. Your code does the actual saving or reading and sends the result back to Claude.

Claude names each note with a path like /memories/rules.md. That path is only a label, not a real place. You decide where your code actually puts each note, such as in a folder on your disk or in a database.

Write the code that saves and reads Claude's notes

For example, your AI agent spends hours moving a large codebase to a new version of a library. At the start, you tell the agent to leave the payments folder alone because another team owns that code. When Claude saves that rule, Claude's response ends with a tool_use block like this one:

json
{
  "type": "tool_use",
  "id": "toolu_01C4D5E6F7G8H9I0J1K2L3M4",
  "name": "memory",
  "input": {
    "command": "create",
    "path": "/memories/rules.md",
    "file_text": "Leave the payments folder alone. Another team owns it.\n"
  }
}

Your code does three things with that command:

  1. Check the path. Make sure the path points inside the memory folder. The next section shows how.
  2. Write the file. Save the file_text in the real file that the path matches.
  3. Send the result. Send Claude a tool_result block with a short message, such as "File created successfully at: /memories/rules.md".

Claude can also send five other commands, and your code needs to carry out each one:

CommandWhat your code does
viewReturns the list of files in a folder, or the text of one file
str_replaceReplaces some text in a file
insertInserts text at a given line of a file
deleteDeletes a file or folder
renameRenames or moves a file or folder

The docs give the exact input and reply for each command.

Protect your other files from Claude's memory commands

Your code uses whatever path Claude sends. Look at this path: /memories/../../secrets.env. It starts with /memories, but each .. means "go up one folder." So the path leads out of the memory folder to a file of secrets.

Code that follows that path lets Claude read, change or delete files that were never notes. Leaving a folder this way is called path traversal. So check every path in every command before your code reads, writes or deletes a file. A rename command has two paths, so check both.

Your code should refuse a command if any of these is true:

  • The path doesn't start with /memories.
  • The path contains .. or a backslash, either of which can lead out of the folder.
  • The file's real location is outside the memory folder. A symbolic link inside the folder can point anywhere, so check where the path really ends up.
  • The command would delete or rename the memory folder itself, along with every note in it.

The docs list more safeguards.

When your code refuses a command, send the error back to Claude in a tool_result with is_error set to true. Name only the path Claude sent, so the real location of your files never appears in the conversation.

Below, build a path that Claude might send and see which file the path reaches.

Loading
Quick check

Your AI agent sorts a large photo library and uses the memory tool. Claude sends a create command with the path /memories/../config/settings.json. What should your code do?

Tell Claude which details to save

Memory can bring back only the details that were saved there. If compaction's summary leaves out a detail that was never saved, that detail is lost. So tell Claude which details to save, for example in your system prompt: "Save each rule and decision for this task in memory."

Saved details come back because of text that the API adds to Claude's system prompt whenever the memory tool is in your tools list. The added text starts with this line:

text
IMPORTANT: ALWAYS VIEW YOUR MEMORY DIRECTORY BEFORE DOING ANYTHING ELSE.

The added text also tells Claude to record progress in memory during the task, because Claude's context window might be reset at any moment.

Compaction replaces only the older messages, not the system prompt. So after a compaction, the added text still tells Claude to view the memory folder first. In the codebase example, Claude can then view its note about the payments folder, and your code returns the rule.

Quick check

Your AI agent plans a conference over many hours and uses compaction and the memory tool. At the start, you tell the agent that the venue needs wheelchair access. After a compaction, the agent suggests a venue that has no wheelchair access. The memory folder has notes about the budget but nothing about access. What should you change?

Key takeaways

  • Details saved in memory survive a compaction, because memory is outside the conversation.
  • The memory tool does no work by itself, so your code saves and reads every note.
  • Check every path in every memory command, because a path can lead out of the memory folder to your other files.
  • You don't need to resend notes after a compaction, because the API tells Claude to view the memory folder first.
  • Memory can bring back only what was saved, so tell Claude which details to save.