Loading

Cache a conversation that has many turns

Lesson 715 min

When your app sends a conversation to the Messages API, each new request sends the entire conversation again: every message from the user and every reply from Claude so far. Each message from the user, with Claude's reply to it, is one turn of the conversation. After ten turns, most of each request is text Claude already read on an earlier turn. When using prompt caching, Claude doesn't have to read that text again from the start, so each turn is faster and cheaper.

To cache a conversation, you add one setting to the request, and each reply from Claude shows whether caching worked.

Each request resends the whole conversation

In this example, a user named Alex is asking Claude about a research paper. When Alex sends a third message, your app sends this list of messages to the Messages API. Claude's replies are shortened here to fit on the page:

python
messages = [
    {"role": "user", "content": "I'm Alex. Here's a paper:\n\n" + paper},
    {"role": "assistant", "content": "Nice to meet you, Alex!"},
    {"role": "user", "content": "What's the main result?"},
    {"role": "assistant", "content": "A small model matched a large one."},
    {"role": "user", "content": "How did they measure that?"},
]

The first four messages come from the previous turn: the three your app sent, and Claude's reply to them. Only the last message, Alex's new question, is new. So the text worth caching is the whole conversation so far, and the conversation gets longer every turn. To cache text, you mark where the text to cache ends, and the API caches everything from the start of the request up to that marker. If you put the marker on one message by hand, the next turn adds messages after that message, and the newest messages aren't cached.

Turn on automatic caching

To keep the newest messages in Alex's conversation cached, use automatic caching. Instead of putting cache_control on one message, you pass it to messages.create() next to model and messages, so it applies to the whole request. The API then puts the marker at the end of each request for you, so the marker moves forward as the conversation grows. The API doesn't remember settings from earlier requests, so include the field in every request, not just the first:

python
import anthropic

client = anthropic.Anthropic()

response = client.messages.create(
    model="claude-opus-5-5",
    max_tokens=4096,
    cache_control={"type": "ephemeral"},  # turns on automatic caching
    system="You are a helpful assistant that remembers our conversation.",
    messages=messages,
)
print(response.usage)

Each time your app sends a new request, the API puts the marker at the end of the request. In Alex's conversation, that's the end of Alex's newest message, so the API caches everything up to and including that message. Each request reads the earlier turns from the cache and writes only the new ones.

Three turns of Alex's conversation. On each turn a marker sits on Alex's newest message. On turns two and three, the messages from the earlier request are read from the cache, and the newer messages are written to it.

If your system prompt never changes, you can also give it a marker of its own, and automatic caching handles the conversation after it.

One platform works differently. Amazon Bedrock (bedrock-runtime) returns a 400 error for the top-level cache_control field on models without automatic caching there. In that case, put the marker on the newest message yourself on every turn. How you do that depends on which Bedrock API you call:

  • InvokeModel: add cache_control to the end of the newest message.
  • Converse: add a cachePoint after the end of the newest message.
Quick check

Your app's conversation grows with every turn. How do you keep the newest messages cached?

Check that caching is working

For each request, the API sends back a response with Claude's reply and a usage field. The usage field gives three counts of tokens. Together, the three counts add up to all the text your app sent in the request:

  • Read from the cache: cache_read_input_tokens
  • Written to the cache: cache_creation_input_tokens
  • Not cached: input_tokens

A turn read from the cache if cache_read_input_tokens is greater than 0. Here are example numbers for three turns of Alex's conversation:

TurnReadWrittenNot cached
1014,0504
214,0506804
314,7303004

When caching works, the read count grows every turn, while the written count stays small.

Short requests aren't cached. On Claude Opus 5.5, a request needs at least 512 tokens, counting the system prompt. Until the conversation reaches that length, both cache counts show 0.

Fix caching when it stops working

If cache_read_input_tokens is lower than on the previous turn, one of three things usually happened:

  1. An earlier message changed. The API reads from the cache only when the earlier messages match exactly. Resend earlier messages exactly as you first sent them.
  2. More than five minutes passed between requests. The cache expires five minutes after the start of the most recent request that used the cache. So if Claude takes four minutes to reply, the user has only one minute left to send the next message. If your users often need more time, add "ttl": "1h" to cache_control for a one-hour cache. Writing to the one-hour cache costs twice as much as normal input. So you save money only if at least two later requests read the cached text.
  3. One request added 20 or more content blocks. The API looks for the cached text only among the last 20 content blocks in the request, and each document is one block. Claude's previous reply and the user's new question also count toward the 20 blocks. If Alex attaches 25 documents to one message, the cached text from the previous turn is too far back, so the API caches everything again. To fix this, also add cache_control to Claude's previous reply, so the API also checks from there. If Claude's previous reply has 20 or more blocks by itself, such as a reply with many citations, add cache_control to the user's previous message instead. If you use the one-hour cache, add "ttl": "1h" to that cache_control too, because a one-hour marker has to come before any five-minute one.

Below, change one thing in Alex's conversation and see what is still read from the cache.

Loading

If you still can't tell why cache_read_input_tokens dropped, use cache diagnostics on the Claude API. On every request, add a diagnostics field with the id of the previous response, or null on the first turn:

diagnostics={"previous_message_id": previous_response.id}

The response then says what changed since the previous request: the model, the system prompt, the tools or the messages.

Key takeaways

  • Pass cache_control to messages.create() on every request to keep the newest messages cached.
  • Check cache_read_input_tokens in each response to see how much was read from the cache.
  • Resend earlier messages exactly as you first sent them.
  • If the cache often expires between your users' messages, use a longer cache.
  • A request with 20 or more new content blocks can break caching. Add a second cache_control to an earlier message to fix it.