Loading

Use prompt caching for system prompts and documents

Lesson 610 min

A support app that answers questions about customer returns sends Claude the store's entire returns policy along with every question. The policy is about 3,000 tokens long, while the customer's question about the policy is only about a dozen. A different customer asks something else, and the app sends the entire policy again.

If you had to answer those questions yourself (without Claude), you would keep the policy open in front of you instead of getting a new copy for every customer. Prompt caching lets the API do something like that, which is quicker and much cheaper. All you do is put the policy at the start of the request, before the question, and mark where the policy ends.

Identify the part of the request you send every time

For this example, look at the request the support app sends to Claude each time a customer asks a question. The instructions and the policy come first, and then the question comes last. The instructions and the policy are the same in every request, so you want the API to store both and reuse them.

Instead of telling the API to "store the policy", you mark where to stop. The API caches everything from the start of the request up to and including the marked block, and that cached text is called the prefix. The next request that begins with the exact same thing that is in the cache reads the prefix in the cache instead of treating it as a brand new thing to process. Reading the prefix costs a fraction of the normal price.

Cache a system prompt

A system prompt holds the instructions you send before the actual messages. Sometimes you write the system prompt as a list of text blocks. To mark where the cached text ends, add a field called cache_control to the last block you want to cache. In this example, that block is the store's returns policy, which the code calls POLICY:

python
response = client.messages.create(
    model="claude-opus-5-5",
    max_tokens=4096,
    system=[
        {"type": "text", "text": "You answer questions about returns."},
        {
            "type": "text",
            "text": POLICY,  # the full returns policy
            "cache_control": {"type": "ephemeral"},  # cache up to here
        },
    ],
    messages=[
        {"role": "user", "content": "Can I return opened headphones?"}
    ],
)
print(response.usage)

The customer's question, "Can I return opened headphones?", goes in the messages, after the cache_control marker, because the question is different each time. The type field is required, even though ephemeral is the only cache type.

What's the actual effect of caching, and how can you tell if it's working? When a request reads the prefix from the cache, you pay less for the tokens in the prefix, and the request is quicker to process. To check that caching is working, look at the usage field in the reply. Here are example numbers for two questions in a row:

Field in usageFirst questionSecond question
cache_creation_input_tokens (written)3,0100
cache_read_input_tokens (read)03,010
input_tokens (after the marker)912

On the first question, the prefix isn't in the cache yet. The API processes the entire prompt and writes the 3,010 tokens of the prefix to the cache as Claude starts replying. On the second question, the prefix is already in the cache, so the API reads those 3,010 tokens and writes nothing. The last row counts the tokens after the marker, which are only the customer's question.

Cache documents too

You can also use prompt caching to cache documents, and not just text. In this example, the support app sends the store's returns policy and warranty as two documents in the user message. Add the cache_control marker to the last document, and put the customer's question after that document:

python
content = [
    {"type": "document",
     "source": {"type": "text", "media_type": "text/plain",
                "data": POLICY}},
    {"type": "document",
     "source": {"type": "text", "media_type": "text/plain",
                "data": WARRANTY},
     "cache_control": {"type": "ephemeral"}},  # cache up to here
    {"type": "text", "text": "Can I return opened headphones?"},
]
messages = [{"role": "user", "content": content}]

One marker is enough for both documents, because the API caches everything from the start of the request through the marked document. If the request also has a system prompt, the API caches the system prompt too. A request's parts always come in the same order: tools, then the system prompt, then the messages. So the system prompt comes before the marked document and doesn't need its own marker.

Quick check

A fire inspector has written 30 inspection reports. Your app asks Claude to check each report against a long fire safety manual, and it sends a separate request for each report. The manual is in the system prompt and has the cache_control marker. The cache is empty when the app sends the first request. What is the earliest moment the other requests can read the cache?

Keep text that changes out of the cache

The API reads the cache only when the prefix is exactly the same as last time. If any text in the prefix changes, the API writes a new prefix to the cache instead of reading the old one.

For example, the support app might add the customer's name and recent orders to the start of the system prompt, so Claude can personalize the answer. Each customer has a different name and different orders, so each customer's requests have a different prefix. The API can't reuse the cached policy from one customer to the next. To fix this, put the customer's name and orders after the marker, next to the customer's question.

In the interactive below, the support app sends one request for each of two customers. Move the marker and the customer's name and orders, and see what the second request does.

Loading

Check that caching will save you money

Prompt caching is for long text, so each model has a minimum prefix length. The minimum is 512 tokens on Claude Opus 5.5, and as many as 4,096 tokens on some older models. If your prefix is shorter than the minimum, Claude answers the request as usual, without caching. You can tell because both cache numbers in usage are 0.

Time also matters. The cache expires five minutes after the start of the most recent request that used the cache. Each read restarts the five minutes. If more than five minutes go by without a request, the next request that actually uses the prefix writes the prefix to the cache again.

Writing to the cache costs a little extra, but reading from the cache saves a lot. A write costs 25% more than normal input. A read costs 10% of the normal price on most models, and less on some newer ones, such as 2.5% on Claude Fable 5.2 and Claude Fable 5.1, and 5% on Claude Opus 5.5 and Claude Sonnet 5.5. The extra cost of the write is worth paying if later requests read the prefix. Even one read is enough to save money, and every read after that saves more. If you send the prefix only once, you pay extra for the write and save nothing.

Quick check

A bank's help app caches its long system prompt, with the default settings. One request writes the cache at 9:00. Three more start at 9:04, 9:08, and 9:12, all with the same system prompt. At what times does a request read the cache?

Key takeaways

  • Put the instructions and documents you send every time at the start of the request. Put anything that changes, like the customer's question, at the end.
  • Add cache_control to the last block you want to cache.
  • Check usage for a write on the first request and reads on later ones.
  • Caching pays when the prefix is long enough and is read again within five minutes.