Loading

Check a request's size and cost before you send it

Lesson 58 min

A company has an app that summarizes PDFs. People upload any PDF they like, and the app sends the PDF to Claude with a request for a summary. One person uploads a two-page memo, and the next a 500-page manual. So the app can't predict how long each request will be. A request that's too long for the model fails. And the longer a request is, the more it costs, so the company wants to cap what one summary can cost.

The API can count a request's tokens before the PDF-summarizing app sends the request, so the app can stop a request that won't fit the model or would cost too much for one summary.

Counting the exact request you plan to send

Token counting is one API call, client.messages.count_tokens(). The call takes the same model and messages as the request you plan to send, and returns the number of input tokens in that request.

For example, the PDF-summarizing app counts the user's PDF plus the line "Please summarize this document." The app counts the PDF and that line with the same model that will write the summary. The model matters because models don't all split text into tokens the same way. The same PDF can come to a different number of tokens on a different model.

The number of input tokens that count_tokens() returns covers everything in the request: the system prompt, the messages with their files, and any tools.

Token counting is free. Token counting and sending messages also have separate rate limits, so counting doesn't use up your limit for sending messages.

When token counting can't count a request

Token counting can't count a file sent by URL or by file ID. So give count_tokens() the file as base64 instead. The real request can still send the file by URL or by file ID.

Quick check

A law firm has an app that uses Claude to answer questions about contracts. The app sends each contract by its file ID. How can the app count a request's tokens before sending the request?

Sending only requests under a token limit you set

Without token counting, the PDF-summarizing app learns that a PDF is too long only when the request fails. And the app sends every PDF that fits the model, however much the summary costs.

With token counting, the PDF-summarizing app calls count_tokens() on each request before sending it. The app sends the request only if the number of tokens that count_tokens() returns is under a limit you set. Otherwise, the app asks the user for a shorter file. The code below shows that check:

python
MAX_INPUT_TOKENS = 200_000  # your limit

# messages is the request to summarize the user's PDF
count = client.messages.count_tokens(model="claude-opus-5-5", messages=messages)

if count.input_tokens > MAX_INPUT_TOKENS:
    print("This file is too long. Try a shorter one.")
else:
    response = client.messages.create(
        model="claude-opus-5-5", max_tokens=4096, messages=messages
    )

You pick the limit from two numbers that the models overview page gives for each model:

  • Context window: the most tokens a model can take in one request, including Claude's answer. Claude Opus 5.5 has a context window of 1 million tokens. Your limit needs to stay below the context window, with room for Claude's answer.
  • Price: the price for each million input tokens. With a limit of 200,000 tokens, the input of one request to Claude Opus 5.5 costs no more than about a fifth of that price.

Why switching models means counting again

Each time the PDF-summarizing app calls count_tokens(), the app names a model in the call, such as model="claude-opus-5-5". The number of tokens that comes back is right only for that model, because models don't all split text into tokens the same way. For example, Claude Opus 4.7 and later models can split the same text into up to about 35 percent more tokens than earlier models.

So when the PDF-summarizing app moves to another model, the app needs to count each request with the new model. A PDF that was under the app's token limit on the old model can be over that limit on the new model.

Quick check

A research company has an app that summarizes reports its users upload. Before sending each report, the app calls count_tokens() and sends the report only if it's under 200,000 tokens. The company now switches the app's requests to a newer model. What else needs to change in the app?

Key takeaways

  • When you can't predict how long a request will be, count its tokens first and send it only if it's under your token limit, because that stops requests that would fail or cost too much.
  • Give count_tokens() files as base64, even if the real request sends them by URL or by file ID, because token counting can't count a file sent that way.
  • Count each request with the model that will answer it, and count again when you switch models, because models don't all split text into tokens the same way.