Claude Academy
Explore
Webinars
Loading
Quiz 1 of 1 · Give Claude the right context
Course quiz
Academy
/
Courses
/
Give Claude the right context
Give Claude the right context
Course quiz
Quiz
10 min
Loading
Previous lesson
Use the memory tool to save details your AI agent needs later
Up next
Completion badge
Quiz 1 of 1 · Give Claude the right context
Course quiz
Put a file in a request
Send Claude an image or a PDF
Reuse a file with the Files API
Answers that point to their sources
Show where Claude's answers about your documents come from
Send Claude only the documents that match a user's question
Count, cache, and batch
Check a request's size and cost before you send it
Use prompt caching for system prompts and documents
Cache a conversation that has many turns
Send Claude hundreds of requests in one batch
Keep an agent inside its context window
Use tokens efficiently so your AI agent can finish long tasks
Use server-side compaction to keep your AI agent working on long tasks
Use the memory tool to save details your AI agent needs later
Quiz
Course quiz
Quiz
Completion badge