Loading

Use tokens efficiently so your AI agent can finish long tasks

Lesson 910 min

Your AI agent sends Claude a new request each time Claude uses a tool. A long task such as finding out why more payments are failing in an online store takes many tool calls. Each request includes every earlier tool call and result, which makes each request bigger than the last. So to make sure that the agent can finish the long task, keep each request smaller than Claude's context window.

Three features can make your agent's requests smaller: tool search, context editing and programmatic tool calling. Which feature should you use first? Each feature cuts something different from what Claude reads: the tool definitions that tell Claude what each tool does, the tool results Claude no longer needs, or the tool results Claude never needed to read.

So start with the feature that matches where your agent's tokens go, then add the others if they fit too.

Choose the feature that fits your agent

Find the row that describes your agent:

If your agentUseWhat the feature does
Has 10 or more tools, and most aren't needed in every requestTool searchKeeps tool definitions out of what Claude reads until Claude looks one up
Runs long tasks full of tool results it no longer needsContext editing (in beta)Replaces the oldest tool results with placeholder text once a request passes a token count you choose
Calls tools many times, and a simple rule could decide which results to keepProgrammatic tool callingHas Claude write code that calls your tools, so only the code's final result reaches Claude

Here's how each feature helps an AI agent that finds out why more payments are failing in an online store. The store runs on 30 small programs called services, such as one for search and one for payments. The agent has 60 tools, such as tools for GitHub and Slack.

Without tool search, every request carries the definitions of all 60 tools. Most requests need only 2 or 3 of those tools. With tool search, Claude looks up the GitHub tools only when it needs to open an issue about the bug. Only those tools' definitions are added to what Claude reads.

To turn on tool search, add one more tool to your tools list: the tool_search_tool_bm25_20251119 tool that Anthropic provides. Claude uses this tool to look up your other tools. Then add "defer_loading": True to the definition of each tool Claude should look up:

python
tools = [
    {"type": "tool_search_tool_bm25_20251119", "name": "tool_search_tool_bm25"},
    {
        "name": "create_github_issue",
        "description": "Open an issue in a GitHub repository",
        "input_schema": {
            "type": "object",
            "properties": {"title": {"type": "string"}},
        },
        "defer_loading": True,
    },
]

Tool search trades a little speed for fewer tokens, because Claude has to look a tool up before it can use the tool. So don't add defer_loading to the tools Claude uses in almost every request. The tool search docs suggest keeping your 3 to 5 most-used tools loaded this way. Claude reads every tool without defer_loading in every request, so you don't need to set it to false.

Context editing

While investigating, the agent reads log files one at a time. Claude reads one log and decides whether the log explains the failed payments. Then Claude moves on to the next log. Each new request resends the full text of every log Claude has already read. So by the 20th log, each request carries the text of 19 logs that Claude no longer needs.

Context editing clears out old tool results, which in this case are the logs. You pick a token count, or use the default of 100,000. When a request grows past that count, the API replaces the oldest tool results with a short note saying each result was removed. The API leaves the most recent few results as they are.

Programmatic tool calling

The payments service might not be the only one failing. To check, Claude makes one tool call per service to find out how often each of the 30 services fails. Without programmatic tool calling, your agent adds each result to the next request like any other tool result. So all 30 results end up in every request after that. With programmatic tool calling, Claude writes a few lines of code that make the 30 calls. The code sorts the results and keeps the top 3. Claude reads only those 3 results.

Claude writes the code before any tool runs. So to decide whether programmatic tool calling fits, ask one question: could you write a rule for the results before seeing them? If yes, programmatic tool calling fits. "Keep the 3 services that fail most" is that kind of rule. If no, programmatic tool calling is a weaker fit because Claude has to read each result to decide what to do next. Reading the logs works this way, since each log tells Claude which log to search next.

Loading
Quick check

Your AI agent answers questions about a codebase. It has 70 tools, but Claude uses only 2 or 3 of them for each question. Which feature should you add first?

Use more than one feature

Tool search, context editing and programmatic tool calling work together because each one cuts something different. The payments agent could use all three features. Tool search would keep most of its 60 tool definitions out of what Claude reads. Context editing would clear the logs Claude no longer needs. Programmatic tool calling would pass Claude only the 3 services that fail most.

Quick check

Your AI agent answers 50 customer emails one after another in one long task. For each email, a tool returns 200 past support tickets. Only the 5 newest tickets help Claude answer that email. After Claude answers an email, Claude doesn't need that email's tickets again. Which features should the agent use?

Key takeaways

  • Every tool call adds to each later request, so a long task can outgrow Claude's context window.
  • Tool search, context editing and programmatic tool calling each cut something different from what Claude reads.
  • When your agent has many tools but uses only a few in each request, use tool search.
  • When a long task fills each request with tool results Claude no longer needs, use context editing.
  • When you could write a rule for the tool results before seeing them, use programmatic tool calling.
  • You can use all three features together.