Loading

Send Claude only the documents that match a user's question

Lesson 49 min

An online store sells kitchen appliances, such as blenders. The store has a help center with thousands of articles, and an app that uses Claude to answer customers' questions. Sending all those articles each time a customer asks something would make every request slow and expensive. So when a customer asks "How do I return an order?", the app first searches the help center for articles about returns. Then the app sends Claude only the few articles it found, along with the customer's question. Retrieving the articles that match a customer's question and having Claude answer from them is called retrieval-augmented generation, or RAG.

The customer also wants to see which articles the answer came from, to read more or double-check it. With citations, Claude's answer comes with the title and source of each article it used. In this store's app, the source is the article's web address. So next to "You can start a return from the Orders page," the app can show a link to the article "How to return an item."

Sending each document with its title and source

The store's app searches the help center for "How do I return an order?" and finds two articles:

  • How to return an item at help.example.com/returns: "Start a return from the Orders page. Returns are free."
  • When you get your refund at help.example.com/refunds: "Refunds arrive within 5 business days."

The store's app sends each article to Claude in a search result block, along with the article's title and web address. The search result block for the article "How to return an item" looks like this:

python
{
    "type": "search_result",
    "source": "help.example.com/returns",  # the article's web address
    "title": "How to return an item",  # the article's title
    "content": [  # the article's text
        {"type": "text", "text": "Start a return from the Orders page. Returns are free."}
    ],
    "citations": {"enabled": True},  # gets you citations
}

Claude cites a search result only if citations are enabled on it, so every search result needs "citations": {"enabled": True}. If some search results have citations enabled and others don't, the API returns an error.

The store's app sends Claude the customer's question and a search result block for each article it found, all in one user message. The question doesn't need extra words such as "cite your sources." Claude adds a citation on its own wherever its answer uses a search result.

What a citation from a search result contains

The API responds with Claude's answer split into text blocks. A text block that uses a search result also has a citations list. For the question "How do I return an order?", one text block looks like this:

python
{
    "type": "text",
    "text": "You can start a return from the Orders page.",  # Claude's words
    "citations": [
        {
            "type": "search_result_location",
            "source": "help.example.com/returns",  # where to link
            "title": "How to return an item",  # the link's label
            "cited_text": "Start a return from the Orders page. Returns are free.",  # the quote
            # ...plus a few fields that locate the quote in your search results
        }
    ],
}

The store's app uses source to link to the article and title to label the link. For example, the app can show the customer an answer like this:

You can start a return from the Orders page (How to return an item). Your refund arrives within 5 business days (When you get your refund).

Quick check

A gardening website has an app that uses Claude to answer questions from its how-to articles. The app sends each matching article as a search result, with citations enabled and the article's web address as the source. How does the app get the web address of each article Claude used?

Searching first, or letting Claude search with a tool

Some customer questions need more than one search. For example, "My blender broke. Can I return it, or is it covered by the warranty?" needs articles about returns and articles about the warranty. The store's app searches the help center once before calling Claude. That one search might not find both kinds of article.

Instead of searching first, the store's app can give Claude a tool that searches the help center. With this tool, Claude decides when to search and writes the search terms. The app runs each search.

When Claude asks for a search, the store's app replies with a tool_result that contains a search result block for each article the search found. That tool_result can't contain anything else, such as text.

When the app searches first, the app searches, sends one user message with the articles and the question, and Claude answers. When Claude asks for a search, Claude calls the tool, the app searches, adds another user message whose tool result contains the articles, and sends the conversation to Claude.

An app can't know ahead of time what each customer will ask. So for each feature, an app usually either searches first or lets Claude search, based on the questions that feature gets:

  • Searching first suits a feature whose questions are all about one topic, such as a help box on the store's returns page that answers questions about returns. For a question like "How do I return an order?", one search for returns finds the right articles. The store's app sends Claude a single request, so the customer gets an answer quickly.
  • Letting Claude search suits a feature that answers questions about anything, such as the store's support chat. For a question like "My blender broke. Can I return it, or is it covered by the warranty?", Claude can search for returns and then search again for the warranty. But each time Claude asks for a search, the store's app has to send Claude another request with what the search found. So even one search takes two requests instead of one, and the customer waits longer.

So the choice comes down to one question: can one search find everything that a feature's questions need? If the answer is yes, searching first is faster, because it takes only one request. If the answer is no, letting Claude search gives answers that cover the whole question.

Quick check

A travel company is adding two features that use Claude. One is a help box on the baggage page that answers questions about baggage, such as "Can I bring a second carry-on?" The other is a trip chat that answers questions about anything to do with a trip, such as "My flight was canceled. Can I get a refund, and does my hotel booking change too?" Which feature should let Claude search the company's help articles with a tool?

Key takeaways

  • Send Claude only the documents that match a question, because sending every document with each question makes requests slow and expensive.
  • Send each document as a search result block with citations enabled, because each citation then gives back the document's source and title for your app to link to.
  • Give Claude a tool that searches your documents only for features whose questions often need more than one search, because searching first takes one request but can miss articles the answer needs.