Loading

Reuse a file with the Files API

Lesson 28 min

A company's app answers employees' questions about the employee handbook. The app sends Claude the whole handbook with every question an employee asks, such as "How many vacation days do I get?" The handbook is a long PDF that's the same in every request. Only the question changes.

The Files API is the part of the Claude API that stores your files. With the Files API, the company's app uploads the employee handbook once. Then each request sends a short file ID in place of the whole handbook. A small request reaches the API faster and stays under the API's limit on request size.

Upload a file to the Files API

Upload the handbook with client.files.upload(). Anthropic stores the handbook and returns a file ID:

python
import anthropic

client = anthropic.Anthropic()

with open("handbook.pdf", "rb") as f:
    uploaded = client.files.upload(
        file=("handbook.pdf", f, "application/pdf"),  # name, file, format
    )

file_id = uploaded.id
print(file_id)  # file_011CNha8iCJcU1wXNR6q4V8w

Your app sends this file ID in every later request about the handbook. So keep the file ID on your server.

Send the file ID in place of the file

To use the handbook in a request, send the handbook's file ID in a document block. A document block is a block with type set to "document". In the document block's source, set type to "file" and file_id to the handbook's file ID. The ask() function below sends any question with the handbook's file ID:

python
def ask(question):
    content = [
        {
            "type": "document",
            "source": {"type": "file", "file_id": file_id},  # the handbook's file ID
        },
        {"type": "text", "text": question},
    ]
    return client.messages.create(
        model="claude-opus-5-5",
        max_tokens=4096,
        messages=[{"role": "user", "content": content}],
    )


# Two questions, one upload
leave = ask("How many weeks of parental leave do employees get?")
vacation = ask("Can I carry unused vacation days into next year?")

A file ID makes each request smaller but not cheaper. Your app sends a short ID in place of the PDF. But the API still gives Claude the whole handbook for each question. So the handbook counts as input tokens in every request, as it would without a file ID.

Quick check

Your app answers customers' questions about a long product manual. Right now the app sends the manual as base64 with every question. What changes if the app uploads the manual once and sends the manual's file ID instead?

Switch to a new file ID when the handbook changes

An uploaded file lasts until you delete the file with client.files.delete(file_id). A deleted file can't be recovered.

You can't edit an uploaded file either. So when the handbook changes, replace the file in this order:

  1. Upload the new handbook, and save the new file ID.
  2. Switch your requests to the new file ID.
  3. Delete the old file.

Delete the old file last, because a request that still uses the old file ID fails with a 404 error once the old file is gone.

Below, upload a new handbook, switch file IDs or delete a file. Then send the question again.

Loading

Key takeaways

  • Upload a file you send in many requests once and send its file ID instead, because a short ID keeps each request small.
  • A file ID makes requests smaller but not cheaper, because the file still counts as input tokens in every request.
  • Switch your requests to a newly uploaded file before you delete the old file, because a request that names a deleted file fails.