Loading

Claude can answer questions about images and PDFs. For example, Claude can tell you the month with the highest sales in a chart or the refund deadline in a contract.

To ask about a file, send the file in the same request as your question.

Put the image or PDF and the text in one message

A message's content is either a single string or a list of content blocks. If content is a single string, the API reads the string as text. To add an image or a PDF, make content a list of two blocks: one for the image or PDF and one for the text. Each block's type field tells the API what the block contains:

To sendSet type toThe block is called
Text"text"a text block
An image (JPEG, PNG, GIF or WebP)"image"an image block
A PDF"document"a document block

Put the image or PDF block before the text block, because Claude tends to give better answers when the image or PDF comes first.

The image or PDF block also needs a source field, which you add to tell the API where the image or PDF comes from. The source can be one of three things:

  • the image or PDF itself, written as text inside your request
  • the public URL of an image or PDF
  • the file ID that the Files API returned when you uploaded the image or PDF earlier

Send an image whether you have the file, a URL or a file ID

Each example sends the drawing vision-example.jpg with the question "How many birds are in this picture?" Only the source field of the image block changes.

A drawing of a sunset over mountains and water. Three small birds fly in the upper-left part of the sky.

vision-example.jpg

Send the image file itself as base64

If the image has no public URL, the API would have nowhere to fetch the image from. Instead, you need to put the image itself in your request. A request is JSON, which is text. Base64 is a way to write any file as text. So convert the image to base64 and put that text in the image block's data field:

python
import base64

with open("vision-example.jpg", "rb") as f:
    image_data = base64.standard_b64encode(f.read()).decode("utf-8")

content = [
    {
        "type": "image",
        "source": {
            "type": "base64",
            "media_type": "image/jpeg",  # the image's format
            "data": image_data,  # the image as base64 text
        },
    },
    {"type": "text", "text": "How many birds are in this picture?"},
]

Send this content in a message, and Claude replies:

There are 3 birds in the picture, flying in the upper-left part of the sky.

Send an image by its public URL

If the image already has a public URL, the API fetches the image from that URL. The URL must start with https://, or the API returns a 400 error. Put the URL in the image block's source:

python
{
    "type": "image",
    "source": {
        "type": "url",
        "url": "https://platform.claude.com/docs/images/vision-example.jpg",
    },
}

Send an image you uploaded earlier by its file ID

If the image is large or goes in many of your requests, upload the image once with the Files API. The Files API stores the image and returns a file ID, a short string that names the stored image:

python
with open("vision-example.jpg", "rb") as f:
    uploaded = client.files.upload(
        file=("vision-example.jpg", f, "image/jpeg"),
    )

Then send uploaded.id in place of the image, and set the type inside source to "file":

python
{
    "type": "image",
    "source": {"type": "file", "file_id": uploaded.id},
}

Send a PDF in a document block

A PDF goes in a document block, which is a block with type set to "document". If you send the PDF itself as base64, also set media_type to application/pdf:

python
with open("model-card.pdf", "rb") as f:
    pdf_data = base64.standard_b64encode(f.read()).decode("utf-8")

content = [
    {
        "type": "document",
        "source": {
            "type": "base64",
            "media_type": "application/pdf",
            "data": pdf_data,
        },
    },
    {"type": "text", "text": "What are the key findings in this document?"},
]

You can also send a PDF by URL or by file ID, in the document block's source.

For each page of a PDF, the API gives Claude two things: an image of the page and the page's text as a string. So Claude answers questions about a PDF's charts and diagrams, not only about the PDF's text.

Below, pick a file and a way to send the file. See how your request changes.

Loading
Quick check

Your app sends Claude a company's annual report as a PDF. The revenue for each quarter appears only in a bar chart, not in the report's text. A user asks which quarter had the highest revenue. Can Claude answer?

Choose between base64, a URL and a file ID

On the Claude API, you can send an image or a PDF as base64, by URL or by file ID. The best way depends on where the file is, how big the file is and how many of your requests include the file. Ask in this order:

  1. Does the file have a public URL? Send the file by URL.
  2. If not, is the file large or does the file go in many of your requests? Upload the file once and send the file ID.
  3. Otherwise, send the file as base64.
Quick check

Your app lets lawyers ask Claude questions about contracts. Each contract is a private 80-page PDF on your server. A lawyer asks many questions about the same contract. How should your app send the contract?

Key takeaways

  • Put the image or PDF block before the text block in your message, because Claude tends to answer best when the file comes first.
  • You don't need to pull charts out of a PDF, because Claude gets an image of every page along with the page's text.
  • Upload a large or reused file that has no public URL and send the file ID, because base64 puts the whole file in every request.