Loading

Send Claude hundreds of requests in one batch

Lesson 88 min

If your app sends Claude hundreds of requests and the replies aren't needed right away, send them to the API together, in one Message Batch. Each request in a batch costs 50% less than a standard request (see batch pricing). Batches suit work like summarizing a large set of documents, labeling data, or testing a prompt against hundreds of examples. In exchange for the lower price, the replies can take up to 24 hours to arrive, and they come back in any order.

Using a batch takes three steps:

  1. Send all the requests in one call.
  2. Get the results once Claude finishes.
  3. Check which requests succeeded or failed, and send the failed ones again.

Choose between a batch and standard requests

Send a Message Batch when your app can wait for Claude's replies. Most batches finish within an hour, but a batch can take up to 24 hours. If a person is waiting for a reply, such as a customer in a chat window, send a standard request instead.

The Message Batches API works on the Claude API, Claude Platform on AWS, and Claude Models on Google Cloud (Anthropic managed). It isn't available on Amazon Bedrock, Microsoft Foundry, or Claude Models on Google Cloud (Google managed). Amazon Bedrock and Google Cloud each have their own way to send requests as a batch.

Quick check

Which of these should your app send as a Message Batch?

Send all the requests in one call

In this example, your app summarizes 400 support tickets, so the batch contains one request for each ticket. Each request in a batch must include two parts:

  • custom_id: an ID you choose for the request. Each result comes back with this ID, so you can tell which ticket a summary belongs to.
  • params: the request itself, with the same fields you pass to client.messages.create(), such as model, max_tokens and messages.

Any ID works, as long as it's unique within the batch, 1 to 64 characters long, and made only of letters, numbers, hyphens and underscores. The ticket's own ID, such as tkt-20931, is the easiest choice, because each result then points straight to its ticket.

The code below makes one request for each ticket, then sends them all with one call to client.messages.batches.create():

python
import anthropic
from anthropic.types.message_create_params import (
    MessageCreateParamsNonStreaming,
)
from anthropic.types.messages.batch_create_params import Request

client = anthropic.Anthropic()

# tickets maps each ticket ID to its text
requests = []
for ticket_id, text in tickets.items():
    prompt = f"Summarize this support ticket in one sentence:\n\n{text}"
    requests.append(
        Request(
            custom_id=ticket_id,  # the ID for this request
            params=MessageCreateParamsNonStreaming(  # what goes to Claude
                model="claude-opus-5-5",
                max_tokens=4096,
                messages=[{"role": "user", "content": prompt}],
            ),
        )
    )

batch = client.messages.batches.create(requests=requests)
# The next steps use batch.id to check on the batch and get its results

Get the results once Claude finishes

batches.create() returns right away, before Claude has answered any requests. Claude answers them later. The batch's processing_status starts as in_progress and changes to ended when every request has finished. To check the status, call client.messages.batches.retrieve() with the batch's ID. The code below checks once a minute, then fetches the results with client.messages.batches.results() once the status is ended:

python
import time

# Check once a minute until the batch ends
while True:
    batch = client.messages.batches.retrieve(batch.id)
    if batch.processing_status == "ended":
        break
    time.sleep(60)

# Store each result under its ticket ID
results = {}
for result in client.messages.batches.results(batch.id):
    results[result.custom_id] = result.result

The code stores each result under its custom_id, so you can look up any ticket's result by the ticket's ID. Results stay available for 29 days after you create the batch.

Lines join five requests to five results by ticket ID. The results are in a different order, and the first request's result is fourth.

Example ticket IDs, with results in a made-up order.

Check which requests succeeded or failed

The batch returns one result for every request, including requests that failed. Each result's type says what happened:

The result's typeWhat happened
succeededClaude replied
erroredThe request hit an error
expiredThe 24 hours ran out before Claude got the request
canceledYou canceled the batch before Claude got the request

You don't pay for errored, expired, or canceled requests. Two kinds of result need a closer look:

  1. A refusal. Claude Opus 5.5 has safety classifiers that can decline a request in some areas, such as cybersecurity and biology. A declined request still comes back as succeeded, so check that its stop_reason isn't "refusal" before you use the reply.
  2. An error. Each errored result includes an error type.
    • If the error type is invalid_request_error, something in the request's format or content isn't valid, such as a missing max_tokens or a field that batches don't support, like stream. Fix the request before you send it again.
    • If the error type is api_error or overloaded_error, the problem was on Anthropic's side, so send the request again unchanged.
    • For any other error type, such as not_found_error or billing_error, look up what the error means. Then check the request and your account settings before you send the request again.

To send failed requests again, put them in a new batch.

Quick check

Your batch has ended. How do you find out which requests failed?

Key takeaways

  • Send requests as a Message Batch when your app doesn't need the replies right away. Each request in a batch costs less than a standard request.
  • A batch can take up to 24 hours, so check its status and get the results once it has ended.
  • The batch returns one result for every request, so check each result's type to find the requests that failed.
  • A refusal still comes back as succeeded, so check stop_reason before you use a reply.
  • Fix a request that failed with invalid_request_error before you send it again in a new batch.