Loading

Show where Claude's answers about your documents come from

Lesson 38 min

An online store sells kitchen appliances, such as blenders. The store has an app that uses Claude to answer customers' questions about returns. With each question, the app sends Claude the returns policy. When Claude tells a customer that an opened blender can be returned within 15 days, the customer wants to see where the returns policy talks about that. Then the customer can double-check the answer and be sure. The store also wants to check that the policy really says 15 days.

With citations, Claude's answer to the customer comes with quotes from the returns policy, along with where each quote is in the policy. Next to "You can return an opened blender within 15 days," the answer includes the policy's own sentence: "Opened blenders can be returned within 15 days."

Get citations for your documents

Your app sends Claude a message that's a list of blocks. The customer's question goes in a text block, which carries plain text. The returns policy goes in a document block, which carries a document such as a PDF or plain text. To get citations, add "citations": {"enabled": True} to the document block. There's no single setting for a whole request. So if your request has several document blocks, add the field to each one. If some blocks have citations enabled and others don't, the API returns an error.

The code below is the document block for the returns policy, sent as plain text:

python
{
    "type": "document",
    "source": {
        "type": "text",
        "media_type": "text/plain",
        "data": returns_policy,  # the policy's text, as a string
    },
    "title": "Returns policy",  # appears in each citation
    "citations": {"enabled": True},  # gets you citations
}

Citations work for PDFs and for files you uploaded with the Files API too. They also work in search result blocks, which carry the results of a search your app runs.

Find each quote and its place in your document

When your app sends the customer's question, the API responds with Claude's answer split into text blocks. Each text block carries some of the answer's text. With citations, a text block that uses the returns policy also has a citations list. For the question "Can I return a blender I already opened?", Claude's answer looks like this:

python
[
    {"type": "text", "text": "Yes. "},
    {
        "type": "text",
        "text": "You can return an opened blender within 15 days",
        "citations": [
            {
                "type": "char_location",
                "cited_text": "Opened blenders can be returned within 15 days. ",  # the quote
                "document_index": 0,  # which document: the first one you sent
                "document_title": "Returns policy",
                "start_char_index": 47,  # where the quote starts
                "end_char_index": 95,  # the first character after the quote
            }
        ],
    },
    {"type": "text", "text": "."},
]

The start_char_index and end_char_index numbers count characters from the start of the returns policy, beginning at 0. If you send a PDF instead, the citation gives page numbers in start_page_number and end_page_number. Pages count from 1. Like end_char_index, end_page_number is one past the end, so a quote that sits only on page 3 has an end_page_number of 4.

One way to show the customer where the answer comes from is a small link next to Claude's words. A citation for a document has no web address, so your app decides what the link opens. For example, the link can open the returns policy at the quoted sentence. The start and end numbers tell your app where that sentence is.

Use the quotes to check what Claude says about your documents

The API copies cited_text straight from your document, so a citation always quotes real text from your document. But Claude's own words next to the quote can still get the policy wrong. The quote lets anyone who reads the answer check Claude's words against the policy itself.

If you send Claude several documents, document_index tells you which document a quote comes from. The first document you send is 0 and the second is 1.

For example, a customer asks: "My opened blender broke after a month. Can I still return it, or is it covered?" The app sends the returns policy first and the warranty second. Claude's answer says two things, and each comes with a quote from one of the documents:

  • The returns policy, with document_index 0:
    • Claude says: "You can return an opened blender only within 15 days."
    • The quote: "Opened blenders can be returned within 15 days."
  • The warranty, with document_index 1:
    • Claude says: "The blender's motor is covered for two years."
    • The quote: "The motor is covered for two years."

Each quote says the same thing as Claude's words, so the answer holds up when someone checks it.

Below, move the documents and see each citation's document_index change.

Loading
Quick check

An online store has an app that uses Claude to answer customers' questions about returns. Claude's answer to a customer says "You can return an opened blender within 30 days." The quote in its citation says "Opened blenders can be returned within 15 days." What does this tell you?

What Claude can and can't cite in your documents

Claude can cite only the text in a document's source, so it can't cite any of these:

  • the title field, even though Claude reads it
  • an image, including an image inside a PDF
  • a scanned PDF with no text in the PDF

For example, Claude can still answer questions about a scanned warranty. But Claude can't cite the warranty, so the answers have no quotes to check.

Quick check

Your app sends Claude a signed lease as a PDF, with citations enabled. The PDF is a scan of the paper lease. Claude answers questions about the lease, but it doesn't cite the lease. Why?

Key takeaways

  • Use citations when people need to see where Claude's answers about your documents come from, because each citation gives a quote and where that quote is in the document.
  • A citation's quote is real text from your document, so people can use it to check whether Claude's words are right.
  • Claude can cite only text, so it can answer questions about images and scanned documents but can't cite them.